---
title: Extended thinking migration
url: https://platform.claude.com/docs/en/build-with-claude/extended-thinking/migration
description: Move requests that set budget_tokens to adaptive thinking and effort.
featureMetadata:
  supportedModels:
    - claude-mythos-preview
    - claude-haiku-4-5-20251001
    - claude-opus-4-6
    - claude-sonnet-4-6
    - claude-opus-4-5-20251101
  supportedPlatforms:
    Claude API: stable
    Amazon Bedrock: stable
    Amazon Bedrock (bedrock-runtime): stable
    Claude Platform on AWS: stable
    Claude Models on Google Cloud (Anthropic managed): stable
    Claude Models on Google Cloud (Google managed): stable
    Microsoft Foundry: stable
---

Let Claude help you with this page

Migrate an existing project:

```text
/claude-api migrate from extended thinking to adaptive thinking in this project, as https://platform.claude.com/docs/en/build-with-claude/extended-thinking/migration describes
```

Check what would break:

```text
/claude-api check what moving off extended thinking changes in this project, as https://platform.claude.com/docs/en/build-with-claude/extended-thinking/migration describes. Don't edit code.
```

## Who needs to migrate

Migrate if your requests set `thinking.type` to `"enabled"` and one of these is true:

* You call Claude Opus 4.6 or Claude Sonnet 4.6. Requests work, but extended thinking is deprecated on these models.
* You’re moving to a Claude 4.7 or later model, such as Claude Opus 5.6. These models return a 400 error for `"enabled"`.

Claude Opus 4.5 and Claude Haiku 4.5 have only extended thinking. Keep `budget_tokens` there until you move to a model that has [adaptive thinking](https://platform.claude.com/docs/en/build-with-claude/thinking/adaptive). Claude Opus 4.5 is deprecated, and [Model deprecations](https://platform.claude.com/docs/en/about-claude/model-deprecations) has its retirement date and replacement.

## Replace the budget with adaptive thinking

Remove `budget_tokens`, set the type to `"adaptive"`, and set the depth with `output_config.effort`. Before the change, the request has a budget:

<CodeGroup>
  ```bash cURL wrap
  # The token comes from ant auth login. A workload or key holder sends its own credential.
  curl https://api.anthropic.com/v1/messages \
    -H "Authorization: Bearer $(ant auth print-credentials --access-token)" \
    -H "anthropic-version: 2026-10-21" \
    -H "content-type: application/json" \
    -d '{
      "model": "claude-sonnet-4-6",
      "max_tokens": 16000,
      "thinking": {"type": "enabled", "budget_tokens": 10000},
      "messages": [{
        "role": "user",
        "content": "A $120 jacket is 25% off, and I have a $15 coupon. Sales tax is 8%. Which should the store apply first for the lowest total, and what do I pay?"
      }]
    }'
  ```

  ```bash CLI
  ant messages create <<'YAML'
  model: claude-sonnet-4-6
  max_tokens: 16000
  thinking:
    type: enabled
    budget_tokens: 10000
  messages:
    - role: user
      content: >-
        A $120 jacket is 25% off, and I have a $15 coupon. Sales
        tax is 8%. Which should the store apply first for the
        lowest total, and what do I pay?
  YAML
  ```

  ```python Python
  client = anthropic.Anthropic()

  prompt = (
      "A $120 jacket is 25% off, and I have a $15 coupon. Sales "
      "tax is 8%. Which should the store apply first for the "
      "lowest total, and what do I pay?"
  )

  response = client.messages.create(
      model="claude-sonnet-4-6",
      max_tokens=16000,
      thinking={"type": "enabled", "budget_tokens": 10000},
      messages=[{"role": "user", "content": prompt}],
  )

  for block in response.content:
      if block.type == "text":
          print(block.text)
  ```

  ```typescript TypeScript
  const client = new Anthropic();

  const prompt =
    "A $120 jacket is 25% off, and I have a $15 coupon. Sales " +
    "tax is 8%. Which should the store apply first for the " +
    "lowest total, and what do I pay?";

  const response = await client.messages.create({
    model: "claude-sonnet-4-6",
    max_tokens: 16000,
    thinking: { type: "enabled", budget_tokens: 10000 },
    messages: [{ role: "user", content: prompt }]
  });

  for (const block of response.content) {
    if (block.type === "text") {
      console.log(block.text);
    }
  }
  ```

  ```csharp C#
  AnthropicClient client = new();

  var prompt =
      "A $120 jacket is 25% off, and I have a $15 coupon. Sales "
      + "tax is 8%. Which should the store apply first for the "
      + "lowest total, and what do I pay?";

  var response = await client.Messages.Create(new MessageCreateParams
  {
      Model = Model.ClaudeSonnet4_6,
      MaxTokens = 16000,
      Thinking = new ThinkingConfigEnabled { BudgetTokens = 10000 },
      Messages = [new UserMessageParam { Content = prompt }],
  });

  foreach (var block in response.Content)
  {
      if (block.TryPickText(out var text))
      {
          Console.WriteLine(text.Text);
      }
  }
  ```

  ```go Go
  client := anthropic.NewClient()
  ctx := context.Background()

  prompt := "A $120 jacket is 25% off, and I have a $15 coupon. Sales " +
  	"tax is 8%. Which should the store apply first for the " +
  	"lowest total, and what do I pay?"

  response, err := client.Messages.New(ctx, anthropic.MessageNewParams{
  	Model:     anthropic.ModelClaudeSonnet4_6,
  	MaxTokens: 16000,
  	Thinking:  anthropic.ThinkingConfigParamOfEnabled(10000),
  	Messages: []anthropic.MessageParam{
  		anthropic.NewUserMessage(anthropic.NewTextBlock(prompt)),
  	},
  })
  if err != nil {
  	log.Fatal(err)
  }

  for _, block := range response.Content {
  	if text, ok := block.AsAny().(anthropic.TextBlock); ok {
  		fmt.Println(text.Text)
  	}
  }
  ```

  ```java Java
  AnthropicClient client = AnthropicOkHttpClient.fromEnv();

  String prompt = "A $120 jacket is 25% off, and I have a $15 coupon. Sales "
      + "tax is 8%. Which should the store apply first for the "
      + "lowest total, and what do I pay?";

  MessageCreateParams params = MessageCreateParams.builder()
      .model(Model.CLAUDE_SONNET_4_6)
      .maxTokens(16000L)
      .enabledThinking(10000L)
      .addUserMessage(prompt)
      .build();

  Message response = client.messages().create(params);

  for (var block : response.content()) {
      block.text().ifPresent(text -> IO.println(text.text()));
  }
  ```

  ```php PHP
  $client = new Client();

  $prompt = 'A $120 jacket is 25% off, and I have a $15 coupon. Sales '
      . 'tax is 8%. Which should the store apply first for the '
      . 'lowest total, and what do I pay?';

  $response = $client->messages->create(
      model: Model::CLAUDE_SONNET_4_6,
      maxTokens: 16000,
      thinking: ['type' => 'enabled', 'budgetTokens' => 10000],
      messages: [['role' => 'user', 'content' => $prompt]],
  );

  foreach ($response->content as $block) {
      if ($block instanceof \Anthropic\Messages\TextBlock) {
          echo $block->text, PHP_EOL;
      }
  }
  ```

  ```ruby Ruby
  client = Anthropic::Client.new

  prompt = "A $120 jacket is 25% off, and I have a $15 coupon. Sales " \
    "tax is 8%. Which should the store apply first for the " \
    "lowest total, and what do I pay?"

  response = client.messages.create(
    model: Anthropic::Model::CLAUDE_SONNET_4_6,
    max_tokens: 16_000,
    thinking: {type: :enabled, budget_tokens: 10_000},
    messages: [{role: "user", content: prompt}]
  )

  response.content.each do |block|
    puts block.text if block.is_a?(Anthropic::Models::TextBlock)
  end
  ```

  ```rust Rust
  let client = Client::from_env()?;

  let prompt = "A $120 jacket is 25% off, and I have a $15 coupon. Sales \
      tax is 8%. Which should the store apply first for the \
      lowest total, and what do I pay?";

  let params = MessageCreateParams::builder()
      .model(Model::ClaudeSonnet4_6)
      .max_tokens(16_000)
      .messages([MessageParam::user(prompt)])
      .thinking(ThinkingConfigEnabled::new(10_000))
      .build();
  let response = client.messages().create(params).await?;

  // text() joins the text blocks and skips the other block types
  println!("{}", response.text());
  ```
</CodeGroup>

After the change, effort controls the depth:

<CodeGroup>
  ```bash cURL wrap
  curl https://api.anthropic.com/v1/messages \
    -H "Authorization: Bearer $(ant auth print-credentials --access-token)" \
    -H "anthropic-version: 2026-10-21" \
    -H "content-type: application/json" \
    -d '{
      "model": "claude-sonnet-4-6",
      "max_tokens": 16000,
      "thinking": {"type": "adaptive"},
      "output_config": {"effort": "high"},
      "messages": [{
        "role": "user",
        "content": "A $120 jacket is 25% off, and I have a $15 coupon. Sales tax is 8%. Which should the store apply first for the lowest total, and what do I pay?"
      }]
    }'
  ```

  ```bash CLI
  ant messages create <<'YAML'
  model: claude-sonnet-4-6
  max_tokens: 16000
  thinking:
    type: adaptive
  output_config:
    effort: high
  messages:
    - role: user
      content: >-
        A $120 jacket is 25% off, and I have a $15 coupon. Sales
        tax is 8%. Which should the store apply first for the
        lowest total, and what do I pay?
  YAML
  ```

  ```python Python
  client = anthropic.Anthropic()

  prompt = (
      "A $120 jacket is 25% off, and I have a $15 coupon. Sales "
      "tax is 8%. Which should the store apply first for the "
      "lowest total, and what do I pay?"
  )

  response = client.messages.create(
      model="claude-sonnet-4-6",
      max_tokens=16000,
      thinking={"type": "adaptive"},
      output_config={"effort": "high"},
      messages=[{"role": "user", "content": prompt}],
  )

  for block in response.content:
      if block.type == "text":
          print(block.text)
  ```

  ```typescript TypeScript
  const client = new Anthropic();

  const prompt =
    "A $120 jacket is 25% off, and I have a $15 coupon. Sales " +
    "tax is 8%. Which should the store apply first for the " +
    "lowest total, and what do I pay?";

  const response = await client.messages.create({
    model: "claude-sonnet-4-6",
    max_tokens: 16000,
    thinking: { type: "adaptive" },
    output_config: { effort: "high" },
    messages: [{ role: "user", content: prompt }]
  });

  for (const block of response.content) {
    if (block.type === "text") {
      console.log(block.text);
    }
  }
  ```

  ```csharp C#
  AnthropicClient client = new();

  var prompt =
      "A $120 jacket is 25% off, and I have a $15 coupon. Sales "
      + "tax is 8%. Which should the store apply first for the "
      + "lowest total, and what do I pay?";

  var response = await client.Messages.Create(new MessageCreateParams
  {
      Model = Model.ClaudeSonnet4_6,
      MaxTokens = 16000,
      Thinking = new ThinkingConfigAdaptive(),
      OutputConfig = new OutputConfig { Effort = Effort.High },
      Messages = [new UserMessageParam { Content = prompt }],
  });

  foreach (var block in response.Content)
  {
      if (block.TryPickText(out var text))
      {
          Console.WriteLine(text.Text);
      }
  }
  ```

  ```go Go
  client := anthropic.NewClient()
  ctx := context.Background()

  prompt := "A $120 jacket is 25% off, and I have a $15 coupon. Sales " +
  	"tax is 8%. Which should the store apply first for the " +
  	"lowest total, and what do I pay?"

  response, err := client.Messages.New(ctx, anthropic.MessageNewParams{
  	Model:     anthropic.ModelClaudeSonnet4_6,
  	MaxTokens: 16000,
  	Thinking: anthropic.ThinkingConfigParamUnion{
  		OfAdaptive: &anthropic.ThinkingConfigAdaptiveParam{},
  	},
  	OutputConfig: anthropic.OutputConfigParam{
  		Effort: anthropic.OutputConfigEffortHigh,
  	},
  	Messages: []anthropic.MessageParam{
  		anthropic.NewUserMessage(anthropic.NewTextBlock(prompt)),
  	},
  })
  if err != nil {
  	log.Fatal(err)
  }

  for _, block := range response.Content {
  	if text, ok := block.AsAny().(anthropic.TextBlock); ok {
  		fmt.Println(text.Text)
  	}
  }
  ```

  ```java Java
  AnthropicClient client = AnthropicOkHttpClient.fromEnv();

  String prompt = "A $120 jacket is 25% off, and I have a $15 coupon. Sales "
      + "tax is 8%. Which should the store apply first for the "
      + "lowest total, and what do I pay?";

  MessageCreateParams params = MessageCreateParams.builder()
      .model(Model.CLAUDE_SONNET_4_6)
      .maxTokens(16000L)
      .thinking(ThinkingConfigAdaptive.builder().build())
      .outputConfig(OutputConfig.builder()
          .effort(OutputConfig.Effort.HIGH)
          .build())
      .addUserMessage(prompt)
      .build();

  Message response = client.messages().create(params);

  for (var block : response.content()) {
      block.text().ifPresent(text -> IO.println(text.text()));
  }
  ```

  ```php PHP
  $client = new Client();

  $prompt = 'A $120 jacket is 25% off, and I have a $15 coupon. Sales '
      . 'tax is 8%. Which should the store apply first for the '
      . 'lowest total, and what do I pay?';

  $response = $client->messages->create(
      model: Model::CLAUDE_SONNET_4_6,
      maxTokens: 16000,
      thinking: ['type' => 'adaptive'],
      outputConfig: ['effort' => 'high'],
      messages: [['role' => 'user', 'content' => $prompt]],
  );

  foreach ($response->content as $block) {
      if ($block instanceof \Anthropic\Messages\TextBlock) {
          echo $block->text, PHP_EOL;
      }
  }
  ```

  ```ruby Ruby
  client = Anthropic::Client.new

  prompt = "A $120 jacket is 25% off, and I have a $15 coupon. Sales " \
    "tax is 8%. Which should the store apply first for the " \
    "lowest total, and what do I pay?"

  response = client.messages.create(
    model: Anthropic::Model::CLAUDE_SONNET_4_6,
    max_tokens: 16_000,
    thinking: {type: :adaptive},
    output_config: {effort: :high},
    messages: [{role: "user", content: prompt}]
  )

  response.content.each do |block|
    puts block.text if block.is_a?(Anthropic::Models::TextBlock)
  end
  ```

  ```rust Rust
  let client = Client::from_env()?;

  let prompt = "A $120 jacket is 25% off, and I have a $15 coupon. Sales \
      tax is 8%. Which should the store apply first for the \
      lowest total, and what do I pay?";

  let params = MessageCreateParams::builder()
      .model(Model::ClaudeSonnet4_6)
      .max_tokens(16_000)
      .messages([MessageParam::user(prompt)])
      .thinking(ThinkingConfigAdaptive::new())
      .output_config(OutputConfig::new().effort(EffortLevel::High))
      .build();
  let response = client.messages().create(params).await?;

  // text() joins the text blocks and skips the other block types
  println!("{}", response.text());
  ```
</CodeGroup>

The first request after the change misses the prompt cache, because the thinking settings are part of the cached prompt.

## Choose an effort level

Start from your model’s level in [Recommended effort levels](https://platform.claude.com/docs/en/build-with-claude/effort#recommended-effort-levels), in Effort. Don’t translate the budget into a level. Compare levels on your own evaluations, as in [Comparing effort levels](https://platform.claude.com/docs/en/build-with-claude/thinking/examples/comparing-effort-levels).

## Remove the interleaved thinking beta

Delete `interleaved-thinking-2025-05-14` from your betas. Adaptive thinking includes [interleaved thinking](https://platform.claude.com/docs/en/build-with-claude/thinking/interleaved) with no beta.

## Handle responses with no thinking

Update code that expects a thinking block in every response.

| Behavior | Extended thinking | Adaptive thinking |
| ----- | ----- | ----- |
| When Claude thinks | At the start of each assistant turn | When the request calls for it |
| Depth | `budget_tokens` | `output_config.effort` |
| Thinking between tool calls | With a beta, on the models in [Interleaving by model](https://platform.claude.com/docs/en/build-with-claude/extended-thinking/reference#interleaving-by-model) | Always possible |
| Final assistant turn | Must start with a thinking block | Can start with any block |
| Forced tool use | Returns an error | Depends on the model |

If you also change models, check two defaults. Claude 4.7 and later models return empty thinking text until you set `display` to `"summarized"`. Claude 4.6 and later models keep earlier thinking blocks in the context and bill them as input, and Claude Haiku 4.5 strips them.

## Test before you move traffic

Run a sample of real requests. Compare answer quality, latency, and `usage.output_tokens_details.thinking_tokens` with your earlier results. If responses end with a `stop_reason` of `max_tokens`, raise `max_tokens` or lower the effort level.

## Checklist

* [ ] Remove `budget_tokens` and set `thinking.type` to `"adaptive"`.
* [ ] Set `output_config.effort` from your own evaluations.
* [ ] Remove the `interleaved-thinking-2025-05-14` beta.
* [ ] Read responses by block type, with or without thinking.
* [ ] Set `display` if you show thinking text.
* [ ] Check that `max_tokens` leaves room for thinking and the answer.

## Earlier versions

To roll back on Claude Opus 4.6 or Claude Sonnet 4.6, restore the budget between turns. The next request misses the cache. Claude 4.7 and later models have no rollback, because they reject `"enabled"`. For retirement dates, see [Model deprecations](https://platform.claude.com/docs/en/about-claude/model-deprecations).

## More on extended thinking

<CardGroup cols={2}>
  <Card title="Extended thinking" icon="clock" href="https://platform.claude.com/docs/en/build-with-claude/extended-thinking">
    A deprecated setting for earlier models. Set a fixed thinking budget with `budget_tokens` where adaptive thinking isn’t available.
  </Card>

  <Card title="Troubleshooting" icon="tool" href="https://platform.claude.com/docs/en/build-with-claude/extended-thinking/troubleshooting">
    Fix errors about `budget_tokens` and `"enabled"`, and thinking that’s missing between tool calls.
  </Card>
</CardGroup>

## Reference

<CardGroup cols={2}>
  <Card title="Extended thinking reference" icon="file" href="https://platform.claude.com/docs/en/build-with-claude/extended-thinking/reference">
    Budget rules, model support, interleaving, turn structure, and caching for extended thinking.
  </Card>
</CardGroup>