---
title: Extended thinking reference
url: https://platform.claude.com/docs/en/build-with-claude/extended-thinking/reference
description: Budget rules, model support, interleaving, turn structure, and caching for extended thinking.
featureMetadata:
  supportedModels:
    - claude-mythos-preview
    - claude-haiku-4-5-20251001
    - claude-opus-4-6
    - claude-sonnet-4-6
    - claude-opus-4-5-20251101
  supportedPlatforms:
    Claude API: stable
    Amazon Bedrock: stable
    Amazon Bedrock (bedrock-runtime): stable
    Claude Platform on AWS: stable
    Claude Models on Google Cloud (Anthropic managed): stable
    Claude Models on Google Cloud (Google managed): stable
    Microsoft Foundry: stable
---

Extended thinking is deprecated. Its blocks, display, streaming, and billing follow the same rules as adaptive thinking, in [Thinking blocks](https://platform.claude.com/docs/en/build-with-claude/thinking/reference/blocks).

## Request fields

(See `thinking_config_enabled` on `messages` in [the API reference](https://platform.claude.com/docs/en/api/messages#thinking_config_enabled).)

## Budget limits

| Limit | Value | At the limit |
| ----- | ----- | ----- |
| Minimum `budget_tokens` | 1,024 tokens | A smaller value returns a 400 error. |
| Maximum | Less than `max_tokens` | An equal or larger value returns a 400 error. |
| Maximum with interleaving | The model’s context window | A larger value returns a 400 error. |
| Budget used up | The value that you set | Not enforced. Use can fall short of it or go over, and `max_tokens` is the hard limit. |

With interleaving, the budget covers all the thinking blocks of one assistant turn, so it can be larger than `max_tokens`.

## Models

| Model | Extended thinking | Adaptive thinking | Effort |
| ----- | ----- | ----- | ----- |
| Claude Mythos Preview | Yes | Yes | Yes |
| Claude Opus 4.6 | Yes, deprecated | Yes | Yes |
| Claude Sonnet 4.6 | Yes, deprecated | Yes | Yes |
| Claude Opus 4.5 | Yes | No | Yes, together with the budget |
| Claude Haiku 4.5 | Yes | No | No |

All other models in [Thinking types by model](https://platform.claude.com/docs/en/build-with-claude/thinking/reference/configuration#thinking-types-by-model), in Thinking configuration, return a 400 error for `"enabled"`. Claude Sonnet 4.5, Claude Opus 4.1, Claude Opus 4, and Claude Sonnet 4 have only extended thinking on platforms that still serve them. [Model deprecations](https://platform.claude.com/docs/en/about-claude/model-deprecations) has their status.

## Interleaving by model

With extended thinking, Claude thinks between tool calls only with the `interleaved-thinking-2025-05-14` beta.

| Model | With the beta |
| ----- | ----- |
| Claude Opus 4.5, Claude Haiku 4.5 | Interleaves |
| Claude Sonnet 4.5, Claude Opus 4.1, Claude Opus 4, Claude Sonnet 4 | Interleaves |
| Claude Sonnet 4.6 | Interleaves. This use is deprecated, so use adaptive thinking. |
| Claude Opus 4.6 | No effect. Only adaptive thinking interleaves. |
| Models that reject `"enabled"` | No effect. Adaptive thinking interleaves with no beta. |

The Claude API, Amazon Bedrock (`bedrock-mantle`), Claude Platform on AWS, Claude Models on Google Cloud (Anthropic managed), and Claude Models on Google Cloud (Google managed) accept the beta on any model, and ignore it where it has no effect. On Amazon Bedrock (`bedrock-runtime`), send it in the `anthropic_beta` array of the request body.

## Turn structure

* Claude thinks at the start of each assistant turn that you don’t prefill.
* The final assistant turn of the request has to start with a thinking block. If it doesn’t, the API serves the request with thinking off.
* The rules in [Thinking with tool use](https://platform.claude.com/docs/en/build-with-claude/thinking/reference/tool-use) apply too.

## Other request fields

| Field | With extended thinking |
| ----- | ----- |
| `tool_choice` | Only `auto` and `none` |
| `max_tokens: 0` | 400 error, so [cache pre-warming](https://platform.claude.com/docs/en/build-with-claude/prompt-caching#pre-warming-the-cache) isn’t possible |
| `temperature`, `top_p`, `top_k` | Limited while thinking is on. See [Sampling parameters](https://platform.claude.com/docs/en/build-with-claude/thinking/reference/configuration#sampling-parameters) in Thinking configuration. |
| A prefilled response | Served with thinking off, on models that accept prefill |

## Prompt caching

A change to `budget_tokens` makes cached messages miss and can make cached tools and system prompts miss too. These counts come from a conversation on Claude Sonnet 4.6 with a breakpoint in the first message:

| Request | Budget | Written to the cache | Read from the cache |
| ----- | ----- | ----- | ----- |
| 1 | 4,000 | 1,370 | 0 |
| 2 | 4,000 | 0 | 1,370 |
| 3 | 8,000 | 1,370 | 0 |

## More on extended thinking

<CardGroup cols={2}>
  <Card title="Extended thinking" icon="clock" href="https://platform.claude.com/docs/en/build-with-claude/extended-thinking">
    A deprecated setting for earlier models. Set a fixed thinking budget with `budget_tokens` where adaptive thinking isn’t available.
  </Card>

  <Card title="Migration" icon="arrow-right" href="https://platform.claude.com/docs/en/build-with-claude/extended-thinking/migration">
    Move requests that set `budget_tokens` to adaptive thinking and effort.
  </Card>

  <Card title="Troubleshooting" icon="tool" href="https://platform.claude.com/docs/en/build-with-claude/extended-thinking/troubleshooting">
    Fix errors about `budget_tokens` and `"enabled"`, and thinking that’s missing between tool calls.
  </Card>
</CardGroup>